# scan-plugins

Claude-based policy/safety scan of changed external marketplace entries.
Companion to [`validate-plugins`](../validate-plugins/) and
[`bump-plugin-shas`](../bump-plugin-shas/).

**Non-blocking by default.** Findings surface as `::warning` annotations and a
step-summary table. Set `fail-on-findings: true` to make policy failures, and
entries that could not be reviewed, fail the job.

**Bot-free.** Needs only Anthropic API auth — either an `ANTHROPIC_API_KEY`
secret, or [Workload Identity Federation](https://github.com/anthropics/claude-code-action/blob/main/docs/setup.md)
inputs (`anthropic-federation-rule-id` etc.) which exchange the calling job's
GitHub OIDC token for a short-lived access token (no static key). If neither
is set, the AI review skips gracefully — so you can add the workflow
everywhere and roll auth out incrementally.

## Static pin check (deterministic, auth-free)

Independent of the AI review — and it runs even when Anthropic auth is absent
— the action statically classifies every MCP server declared in each target's
`.mcp.json` (and `plugin.json` `mcpServers`). A server whose `command` is a
package-manager runner (`npx`/`bunx`/`uvx`/`pipx`) with a **floating** spec —
a dist-tag like `@latest`, a version range, or a bare unversioned name that
isn't locally vendored — launches registry-resolved code at session start,
which the entry's pinned source SHA does not fix.

- Detection is **always on**: `::warning` per floating server, an
  `Unpinned auto-exec` column in the summary, and
  `unpinned_autoexec_runtime`/`unpinned_autoexec_specs` fields on the
  `scanned`/`pin-scanned` outputs.
- **Severity is per-consumer**: `fail-on-unpinned-autoexec: true` makes any
  non-waived floating launcher fail the job; the default only annotates.
- **Exceptions** are package-grained waivers in a repo-local file passed via
  `launch-shape-waivers` (see `action.yml` for the line format). Every
  floating spec of an entry must match an adjudicated prefix or the finding
  stands.

Package invocations inside `skills/`, `commands/`, or `agents/` markdown are
deliberately out of scope: those run agent-invoked and permission-gated, a
different trust shape from a session-start auto-launch.

The pin check checks each entry out with symlinks as plain files and no LFS
smudge, so it reads only file content of
the pinned commit. If an entry's `.mcp.json`, `plugin.json` or `.claude-plugin`
folder is committed as a symlink, or a manifest is stored through git LFS, the
check does not follow or fetch it: the entry gets a `pin-state not assessed`
warning and `assessed: false` in `pin-scanned`. The job does not fail on this,
even with `fail-on-unpinned-autoexec: true`; gate on `assessed` to block it.
A bare package name under a symlinked `node_modules` counts as floating.

Classifier logic lives in [`lib/pin-check.sh`](lib/pin-check.sh) (see its
provenance header) with golden vectors in
[`test-pin-check.sh`](test-pin-check.sh).

## The policy prompt

The bundled [`policy/prompt.md`](policy/prompt.md) is **intentionally
minimal** — it cites the public Software Directory Policy and Acceptable Use
Policy and asks for a pass/fail verdict, without enumerating specific
detection heuristics.

Organizations running this action should maintain a more detailed prompt in a
**private** location (so detection logic and regression fixtures aren't
published alongside the deployed scanner) and pass it via the `policy-prompt`
input:

```yaml
      - uses: anthropics/claude-plugins-community/.github/actions/scan-plugins@<PINNED-SHA>
        with:
          anthropic-api-key: ${{ secrets.ANTHROPIC_API_KEY }}
          policy-prompt: .github/policy/prompt.md   # repo-local, synced from private source
```

The output shape is in [`policy/schema.json`](policy/schema.json). The model
answers with its five required fields only: what a private prompt asks for beyond
them goes into `violations`.

## What it does

1. Determines targets: external entries that changed vs `base-ref` (or all
   external entries if `scan-all-external: true`).
2. For each target: fetch the pinned SHA into an isolated temp dir (same
   SSRF allowlist, quoting, and `--` discipline as `validate-plugins`).
   Nothing is checked out for the review: the files are read from git objects.
3. Send the policy prompt and all the plugin's files to Claude with **no tools**,
   in one request if there are at most 1.5 MB of text
   ([`scripts/review.py`](scripts/review.py)). The model sees only the request: it
   can't read the runner, run anything or use the network.
   A larger plugin is sent in up to 40 parts of at most 1 MB: every file is in at
   least one, the list of files and the manifests, hooks and MCP configuration at
   their usual paths are in all of them, and the plugin passes only if every part
   does. Each part is judged by
   itself, so a problem that shows only in two files of different parts can be
   missed. Zip archives of at most 4 KB are shown as hex.
   Images, fonts and documents are listed without their content. A plugin is not
   reviewed (see 4) if it has any other file that isn't text, a submodule, a Git
   LFS file or other git filter, a symlink that doesn't lead straight to one of
   its own files, names that differ only in case, one file with too
   much text for a part, more than 40 parts or over 5,000 files. The consumer's
   `policy-prompt` should come from a trusted ref, not from the change under
   review.
4. Parse the JSON verdict, redact credential-shaped strings from it, and emit
   `::warning` (or `::error` if `fail-on-findings`) annotations with line
   numbers into `marketplace.json`. An entry that cannot be reviewed at all
   (clone failure, too large, error, timeout, an answer that isn't exactly a
   verdict) is listed as "not
   assessed" and, with `fail-on-findings`, fails the step instead of passing
   unreviewed; the log carries a short redacted diagnostic, never the raw
   model output.
5. Write a step-summary table with passes/violations and the
   network-calls/software-install flags.

## Usage

> **Always pin to a commit SHA, never `@main`.** See `../validate-plugins/RELEASING.md`.

```yaml
# .github/workflows/scan-plugins.yml
name: Scan Plugins
on:
  pull_request:
    paths:
      - '.claude-plugin/**'

jobs:
  scan:
    runs-on: ubuntu-latest
    permissions:
      contents: read
      id-token: write   # only needed for the WIF auth path
    steps:
      - uses: actions/checkout@v4
        with:
          fetch-depth: 0
      - uses: anthropics/claude-plugins-community/.github/actions/scan-plugins@<PINNED-SHA>
        with:
          # Auth: EITHER a static key …
          anthropic-api-key: ${{ secrets.ANTHROPIC_API_KEY }}
          # … OR Workload Identity Federation (no static key; needs
          # id-token: write above). Set one or the other, not both.
          # anthropic-federation-rule-id: fdrl_...
          # anthropic-organization-id: <org-uuid>
          # anthropic-service-account-id: svac_...
          # fail-on-findings: "true"   # uncomment to hard-block
```

## Inputs

| Input | Default | |
|---|---|---|
| `anthropic-api-key` | `""` | static key. If neither this nor `anthropic-federation-rule-id` is set, the scan is skipped (graceful no-op) |
| `anthropic-federation-rule-id` | `""` | WIF rule ID (`fdrl_...`). When set, the action mints a GitHub OIDC token and exchanges it. Requires `permissions: id-token: write` on the calling job |
| `anthropic-organization-id` | `""` | required when `anthropic-federation-rule-id` is set |
| `anthropic-service-account-id` | `""` | required when `anthropic-federation-rule-id` is set |
| `marketplace-path` | `.claude-plugin/marketplace.json` | |
| `base-ref` | PR base / push `before` / `origin/main` | |
| `fail-on-findings` | `false` | if true, `passes:false` fails the job, and so does an entry that could not be reviewed ("not assessed") |
| `scan-all-external` | `false` | nightly full-sweep mode |
| `policy-prompt` | bundled `policy/prompt.md` | override with a repo-local file |
| `allowed-hosts` | `github.com gitlab.com bitbucket.org` | SSRF allowlist |
| `model` | `claude-opus-4-8` | model that reviews each plugin |
| `scan-timeout-secs` | `300` | timeout for each request; a large plugin takes several |

## Outputs

| Output | |
|---|---|
| `scanned` | JSON array of full verdicts `{name, passes, summary, violations, may_make_external_network_calls, may_download_additional_software}` |
| `failed` | JSON array of plugin names with `passes:false` |
| `result` | `pass` / `fail` / `skipped` |

## Isolation note

This runs as a step inside the calling job, so it shares that job's
`GITHUB_TOKEN`. The model has no tools, so text in a plugin can at most change
its own verdict; the policy prompt, a strict check of the answer's shape and
human review are the limits on that. For repos accepting fully untrusted
submissions, run this action in a separate job with `permissions: {}` for
stronger isolation — see the consuming-workflow example above (already
`contents: read` only).
