# validate-plugins

Canonical CI validation for Claude plugin marketplace repositories. One composite
action that runs every check, designed to be dropped into any `*-plugins` repo
unchanged.

## Design: zero schema maintenance

The source of truth for the marketplace/plugin schema is the Zod definition
inside `@anthropic-ai/claude-code`. This action installs that package fresh on
every run and uses `claude plugin validate` as the canonical correctness check
(step 20). There is **no vendored or fetched JSON Schema** to keep in sync.

On top of canonical correctness, step 11 applies a static set of
**security/policy invariants** (I1–I9) that are intentionally stricter than the
canonical schema. These do not track upstream — they are this org's policy floor.

| Layer | Step | Tracks upstream? |
|---|---|---|
| Canonical schema | 20: `claude plugin validate` | Yes — fresh CLI install each run |
| Security/policy | 11: invariants I1–I9 | No — static by design |
| Per-plugin quality | 30/40/41: clone/validate/aux-parse | Yes — uses same CLI |

## What it checks

| Step | Scope | Check |
|---|---|---|
| **11 invariants** | full marketplace | I1–I9 hardening rules (sort, dups, desc bounds, https-only, SHA-pin required, filename match, no-direct-edit, vendored-path-exists, no shell metacharacters) |
| **20 cli-marketplace** | full marketplace | `claude plugin validate <marketplace.json>` — the canonical schema check |
| **30 cli-external** | changed entries (or all, if `validate-all-external`) | clone each external plugin at its pinned SHA. For entries that ship a `plugin.json`, run `claude plugin validate` against it — exactly as strict as the CLI, extra keys fail. For `strict:false` (skills-only) entries with no `plugin.json`, synthesize a minimal manifest (mirrors how the marketplace loads them) and validate that, instead of failing for a missing manifest. |
| **40 cli-local** | changed folders | `claude plugin validate` on each in-repo plugin folder the PR touched |
| **41 aux-files** | changed folders | JSON-parse `.mcp.json` / `.lsp.json` / `hooks/hooks.json` (runtime always-probes these; malformed = crash) |

Steps 11/20 always run on the full file. Steps 30/40/41 are diff-gated for fast
PR CI; step 30 has an `validate-all-external` mode for nightly drift detection.

## Usage

> **Always pin to a commit SHA, never `@main`.** See [RELEASING.md](RELEASING.md).

### PR validation

```yaml
# .github/workflows/validate-plugins.yml
name: Validate Plugins
on:
  pull_request:
    paths:
      - '.claude-plugin/**'
      - 'plugins/**'
      - '*/.claude-plugin/**'
      - '*/agents/**'
      - '*/skills/**'
      - '*/commands/**'

jobs:
  validate:
    runs-on: ubuntu-latest
    permissions:
      contents: read
    steps:
      - uses: actions/checkout@v4
        with:
          fetch-depth: 0
      - uses: anthropics/claude-plugins-community/.github/actions/validate-plugins@<PINNED-SHA>
        with:
          marketplace-path: .claude-plugin/marketplace.json
```

### Nightly drift detection

Catches external repos that were deleted or force-pushed past their pinned SHA.

```yaml
# .github/workflows/validate-plugins-nightly.yml
name: Validate Plugins (nightly drift check)
on:
  schedule:
    - cron: '23 7 * * *'
  workflow_dispatch:

jobs:
  drift:
    runs-on: ubuntu-latest
    permissions:
      contents: read
    steps:
      - uses: actions/checkout@v4
        with:
          fetch-depth: 0
      - uses: anthropics/claude-plugins-community/.github/actions/validate-plugins@<PINNED-SHA>
        with:
          validate-all-external: "true"
          skip-local-folders: "true"
```

### Per-file repos

Repos that store one entry per file (e.g. `.claude-plugin/plugins/<name>.json`):

```yaml
        with:
          marketplace-path: .claude-plugin/marketplace.json
          entries-dir: .claude-plugin/plugins
```

## Inputs

| Input | Default | Notes |
|---|---|---|
| `marketplace-path` | `.claude-plugin/marketplace.json` | |
| `entries-dir` | `""` | set for per-file repos; enables I6/I7 |
| `base-ref` | PR base / push `before` / `origin/main` | diff base for change detection |
| `warn-invariants` | `"I1 I3 I5 I8"` | invariant codes treated as WARN instead of ERROR |
| `sha-exempt` | `""` | plugin names allowed to omit `source.sha` (I5); malformed SHAs still fail; pair with the same list on bump-plugin-shas |
| `command-exempt` | `""` | plugin names allowed to use a `{"source":"command"}` source; listed names skip I5 and step 30, and `source.command` must be plain space-separated words of `[A-Za-z0-9._/=:-]` (I9). Unlisted command sources still fail |
| `scope-errors-to-changed` | `false` | when `true`, a per-entry invariant violation (I3-I6, I8-I11) on an entry the PR did **not** change is downgraded ERROR→WARNING, so a preexisting base-branch defect can't block an unrelated PR; the entry-name-less whole-marketplace invariants (I1/I2/I7) always error. Defeated by `fail-on-warnings`. |
| `skip-external` | `false` | disable step 30 |
| `skip-local-folders` | `false` | disable steps 40/41 |
| `fail-on-warnings` | `false` | treat warnings as failures (steps 11/20/40) |
| `validate-all-external` | `false` | step 30 scans all external entries (nightly drift) |
| `claude-cli-version` | `latest` | **Consumers MUST pin a version** and let renovate/dependabot bump it. `latest` is the fallback only. |
| `external-timeout-secs` | `120` | per-plugin clone+validate timeout |
| `allowed-hosts` | `github.com gitlab.com bitbucket.org` | SSRF allowlist for clone hosts |
| `npm-registry` | `""` | optional internal npm mirror |

## Outputs

| Output | |
|---|---|
| `changed-entries` | JSON array of entry names |
| `changed-external` | JSON array of `{name, source, strict}` — `strict` is `false` only when explicitly set; absent/null ⇒ treated as strict |
| `changed-folders` | JSON array of folder paths |
| `result` | `pass` / `fail` |
| `report-path` | markdown report path |

## Invariants reference

Shape-agnostic: applied to whichever fields are present on `source`, so new
source kinds added by the CLI are hardened automatically.

| # | Rule |
|---|---|
| I1 | `plugins[]` is alpha-sorted by `name` |
| I2 | No duplicate `name` values |
| I3 | `description` is 10–2000 chars, no leading/trailing whitespace |
| I4 | `source.url`/`source.repo` matches `^https://[A-Za-z0-9./_-]+$` or `owner/repo` |
| I5 | Every external source has a 40-char lowercase hex `sha` |
| I6 | (per-file) `plugins/<x>.json` has `.name == "x"` |
| I7 | (per-file) PR does not edit assembled `marketplace.json` directly |
| I8 | Vendored `source` path exists and contains `.claude-plugin/plugin.json` |
| I9 | All string fields under `source` contain no shell metacharacters |
| I10 | `name`/`description` contain no hidden-Unicode (zero-width, BOM, bidi controls) |
| I11 | `name` matches `^[a-z0-9][a-z0-9-]{1,63}$` |

## Security model

- External plugin validation (step 30) clones into an isolated temp directory,
  checks out the exact pinned SHA, and runs only `claude plugin validate`
  (a static manifest check). **No code from the cloned repo is executed.**
- For a `strict:false` entry with no `plugin.json`, step 30 writes a synthesized
  minimal manifest into the isolated clone dir (via `jq -n`, a system tool)
  before validating. Nothing from the cloned repo is read or run to produce it,
  and the clone dir is discarded after validation.
- **SSRF guard:** before any clone, the URL host is checked against
  `allowed-hosts`. Bare IP addresses are always rejected.
- All contributor-controlled values (`url`, `repo`, `sha`, `path`) are
  re-validated with `assert_safe_*` helpers immediately before shell use, in
  addition to invariant checks. Every interpolation is double-quoted and `--`
  end-of-options markers are used on all git invocations.
- The consuming workflow should set `permissions: contents: read`.

## Running locally

```bash
export ACTION_PATH=.github/actions/validate-plugins
export VALIDATE_TMP=/tmp/validate-plugins
export BASE_REF=origin/main
export MARKETPLACE_PATH=.claude-plugin/marketplace.json
export ALLOWED_HOSTS="github.com gitlab.com bitbucket.org"
mkdir -p "$VALIDATE_TMP"

bash $ACTION_PATH/scripts/00-detect-changes.sh
bash $ACTION_PATH/scripts/11-validate-invariants.sh
bash $ACTION_PATH/scripts/20-validate-cli-marketplace.sh
bash $ACTION_PATH/scripts/30-validate-cli-external.sh
bash $ACTION_PATH/scripts/40-validate-cli-local.sh
bash $ACTION_PATH/scripts/41-validate-aux-files.sh
bash $ACTION_PATH/scripts/90-report.sh
```
